---
title: Claude Sonnet 5.5
url: https://platform.claude.com/docs/en/models/sonnet-5-5/overview
description: "Claude Sonnet 5.5 reference: lifecycle status, model IDs on every platform, context window, output limits, pricing, and migration resources. Claude Sonnet 5.5 is a legacy model; Claude Sonnet 5.6 is the current Sonnet model."
---

**Legacy.** Released September 28, 2026.

Although Claude Sonnet 5.5 is still available, you should consider migrating to Claude Sonnet 5.6. [See Claude Sonnet 5.6](https://platform.claude.com/docs/en/models/sonnet-5-6/overview) · [Migrate to Claude Sonnet 5.6](https://platform.claude.com/docs/en/models/sonnet-5-6/migration-guide#migrating-from-claude-sonnet-5-5)

Model ID: `claude-sonnet-5-5`

Context window: 1M tokens · Max output: 128K tokens · Input pricing: $2 / MTok · Output pricing: $10 / MTok

[Announcement](https://www.anthropic.com/claude-sonnet-5-5)

## How it compares to the current lineup

| Model | Context | Max output | Price / MTok | Thinking | Default effort | Knowledge cutoff |
| :---- | :---- | :---- | :---- | :---- | :---- | :---- |
| [Claude Fable 5.2](https://platform.claude.com/docs/en/models/fable-5-2/overview) | 1M | 128K | $8 / $40 | Adaptive (always on) | `high` | Jun 2026 |
| [Claude Opus 5.6](https://platform.claude.com/docs/en/models/opus-5-6/overview) | 1M | 128K | $4 / $20 | Adaptive (always on) | `medium` | Oct 2026 |
| [Claude Sonnet 5.6](https://platform.claude.com/docs/en/models/sonnet-5-6/overview) | 1M | 128K | $2 / $10 | Adaptive (always on) | `medium` | Oct 2026 |
| **Claude Sonnet 5.5** (this model) | 1M | 128K | $2 / $10 | Adaptive | `high` | Jun 2026 |
| [Claude Haiku 5.5](https://platform.claude.com/docs/en/models/haiku-5-5/overview) | 1M | 128K | From $0.10 / $0.50 | Adaptive | `medium` | Jun 2026 |

* **Context:** 1M tokens is roughly 555k words or 2.5M Unicode characters on the current tokenizer (introduced with Claude Opus 4.7); models before it fit about 750k words in 1M tokens. 200k tokens is roughly 150k words.
* **Max output:** Synchronous Messages API limit. On the Message Batches API, Claude Opus 5.5, Claude Opus 5, Claude Sonnet 5.5, Claude Sonnet 5, Claude Haiku 5.5, Claude Opus 4.8, Claude Opus 4.7, Claude Opus 4.6, and Claude Sonnet 4.6 support up to 300k output tokens with the output-300k-2026-03-24 beta header.
* **Price / MTok:** Input / output, base price per million tokens. Batch API requests are 50% off; prompt caching reads cost 10% of the base input price (2.5% on Claude Fable 5.2, Claude Mythos 5.2, Claude Fable 5.1, and Claude Mythos 5.1, 5% on Claude Opus 5.6, Claude Opus 5.5, Claude Sonnet 5.6, and Claude Sonnet 5.5). See Pricing for the full list.
* **Thinking:** Adaptive thinking lets the model decide how much to think, steered by effort. Extended thinking is the manual budget\_tokens mode on earlier models.
* **Default effort:** The effort parameter’s default on the Claude API. Models without a value don’t support the parameter.
* **Knowledge cutoff:** Reliable knowledge cutoff: the date through which the model’s knowledge is most extensive and reliable.

## Specifications

### Model IDs

| Platform | Model ID |
| :---- | :---- |
| Claude API | `claude-sonnet-5-5` |
| [Amazon Bedrock](https://platform.claude.com/docs/en/build-with-claude/claude-in-amazon-bedrock) | `anthropic.claude-sonnet-5-5` |
| [Amazon Bedrock (bedrock-runtime)](https://platform.claude.com/docs/en/build-with-claude/claude-on-amazon-bedrock-legacy) | `global.anthropic.claude-sonnet-5-5` |
| [Claude Models on Google Cloud (Google managed)](https://platform.claude.com/docs/en/build-with-claude/claude-models-on-google-cloud/google-managed) | `claude-sonnet-5-5` |
| [Microsoft Foundry](https://platform.claude.com/docs/en/build-with-claude/claude-in-microsoft-foundry) | `claude-sonnet-5-5` |
| [Claude Platform on AWS](https://platform.claude.com/docs/en/build-with-claude/claude-platform-on-aws) | `claude-sonnet-5-5` |
| [Claude Models on Google Cloud (Anthropic managed)](https://platform.claude.com/docs/en/build-with-claude/claude-models-on-google-cloud/anthropic-managed) | `claude-sonnet-5-5` |

### Pricing

| Feature | Value |
| :---- | :---- |
| Input | $2 / MTok |
| Output | $10 / MTok |
| [5m cache write](https://platform.claude.com/docs/en/build-with-claude/prompt-caching) | $2.50 / MTok |
| [1h cache write](https://platform.claude.com/docs/en/build-with-claude/prompt-caching) | $4 / MTok |
| [Cache read](https://platform.claude.com/docs/en/build-with-claude/prompt-caching) | $0.10 / MTok |
| [Batch API](https://platform.claude.com/docs/en/build-with-claude/batch-processing) | 50% discount on input and output |

[Full price list](https://platform.claude.com/docs/en/about-claude/pricing)

### Capabilities

| Feature | Value |
| :---- | :---- |
| [Context window](https://platform.claude.com/docs/en/build-with-claude/context-windows) | 1M tokens |
| Max output | 128K tokens |
| [Max output (Batch API, beta)](https://platform.claude.com/docs/en/build-with-claude/batch-processing#extended-output-beta) | 300K tokens |
| [Thinking](https://platform.claude.com/docs/en/build-with-claude/thinking) | Adaptive |
| [Default effort](https://platform.claude.com/docs/en/build-with-claude/effort) | `high` |
| Input → output | Text and images → text |
| Reliable knowledge cutoff | Jun 2026 |
| Training data cutoff | Jun 2026 |

### Availability

| Feature | Value |
| :---- | :---- |
| [Status](https://platform.claude.com/docs/en/about-claude/model-deprecations) | Active (legacy) |
| Released | September 28, 2026 |
| Retirement | Not sooner than September 28, 2027 |
| Platforms | Claude API, [Amazon Bedrock](https://platform.claude.com/docs/en/build-with-claude/claude-in-amazon-bedrock), [Amazon Bedrock (bedrock-runtime)](https://platform.claude.com/docs/en/build-with-claude/claude-on-amazon-bedrock-legacy), [Claude Models on Google Cloud (Google managed)](https://platform.claude.com/docs/en/build-with-claude/claude-models-on-google-cloud/google-managed), [Microsoft Foundry](https://platform.claude.com/docs/en/build-with-claude/claude-in-microsoft-foundry), [Claude Platform on AWS](https://platform.claude.com/docs/en/build-with-claude/claude-platform-on-aws), [Claude Models on Google Cloud (Anthropic managed)](https://platform.claude.com/docs/en/build-with-claude/claude-models-on-google-cloud/anthropic-managed) |

## Good to know

* [Adaptive thinking](https://platform.claude.com/docs/en/build-with-claude/thinking/adaptive) is on by default. To [turn off up-front thinking](https://platform.claude.com/docs/en/build-with-claude/thinking/turn-off), send the lowest setting, `thinking: {type: "between_tools"}`, at `high` effort or below. The `"disabled"` type returns a 400 error.
* Setting `temperature`, `top_p`, or `top_k` returns a 400 error.
* The minimum cacheable prompt length is 512 tokens. See [Prompt caching](https://platform.claude.com/docs/en/build-with-claude/prompt-caching#cache-limitations).
* On the [Message Batches API](https://platform.claude.com/docs/en/build-with-claude/batch-processing#extended-output-beta), Claude Sonnet 5.5 supports up to 300k output tokens with the `output-300k-2026-03-24` beta header.
* Query limits and capabilities programmatically with the [Models API](https://platform.claude.com/docs/en/api/models/list).

## Resources

<CardGroup cols={3}>
  <Card title="Migrate to Claude Sonnet 5.6" icon="arrows-left-right" href="https://platform.claude.com/docs/en/models/sonnet-5-6/migration-guide#migrating-from-claude-sonnet-5-5">
    What changes when moving from Claude Sonnet 5.5 to Claude Sonnet 5.6.
  </Card>

  <Card title="Claude Sonnet 5.6" icon="arrow-right" href="https://platform.claude.com/docs/en/models/sonnet-5-6/overview">
    The current Sonnet model: overview, specs, and resources.
  </Card>

  <Card title="Prompting Claude Sonnet 5.5" icon="lightbulb" href="https://platform.claude.com/docs/en/build-with-claude/prompt-engineering/prompting-claude-sonnet-5-5">
    Behavioral differences and prompting patterns specific to Claude Sonnet 5.5.
  </Card>

  <Card title="Effort" icon="sliders" href="https://platform.claude.com/docs/en/build-with-claude/effort">
    The control for thinking depth, latency, and cost. Choose a level for each workload.
  </Card>

  <Card title="Adaptive thinking" icon="brain" href="https://platform.claude.com/docs/en/build-with-claude/thinking/adaptive">
    How adaptive thinking works, and how to steer it with effort and prompts.
  </Card>
</CardGroup>

## Reference

<CardGroup cols={3}>
  <Card title="System prompt" icon="text" href="https://platform.claude.com/docs/en/release-notes/system-prompts/claude-sonnet-5-5">
    The system prompt Claude Sonnet 5.5 uses on claude.ai and the Claude apps.
  </Card>

  <Card title="System card" icon="file" href="https://www.anthropic.com/document/claude-sonnet-5-5-system-card">
    Safety evaluations and deployment decisions for Claude Sonnet 5.5.
  </Card>

  <Card title="Pricing" icon="coins" href="https://platform.claude.com/docs/en/about-claude/pricing">
    Full price list, including batch discounts and prompt caching rates.
  </Card>

  <Card title="Model IDs and versioning" icon="fingerprint" href="https://platform.claude.com/docs/en/about-claude/models/model-ids-and-versions">
    How model IDs, aliases, and pinned snapshots work.
  </Card>

  <Card title="Model deprecations" icon="clock" href="https://platform.claude.com/docs/en/about-claude/model-deprecations">
    Lifecycle status and retirement commitments for every Claude model.
  </Card>
</CardGroup>
